---
name: alts-brief
description: >-
  Prepare a meeting-ready alternative-investments brief for a client, household, IRA, trust, or named account before a review: pulls the alts book from the alts platforms, iCapital, Addepar and CAIS (positions, NAV vs. commitment, called and unfunded amounts, contributions/distributions/subscriptions/redemptions, lockups, and the platform's own IRR/TVPI/DPI/RVPI) and sits it beside the liquid book and IPS target from the portfolio platform (Orion Connect, Addepar or Envestnet), then flags cash needed for capital calls, alts % vs. target, concentration, unfunded concentration, and stale as-of data. Cites the source platform on every figure. Does not recommend funds, forecast NAVs/IRRs, or simulate allocation changes. Triggers on "alts brief", "/alts-brief", "prep the [client]'s alts review", "what's going on with [client]'s PE/private investments", "how's [client] doing on their alts", or any request to review a household's alternative investment positions before a meeting.
---

# Alts Brief

Give an advisor a clear, meeting-ready read on a household's alternative investments: what's on platform, how it's tracking against their goals, and what needs attention — sitting alongside the liquid book so the advisor can see the whole household, not just the alts sleeve in isolation.

Handle client data the way @${CLAUDE_PLUGIN_ROOT}/partials/rules/client-data.md says.

## Inputs

Required: **client/household name**. Optional: an as-of/cutoff date if the advisor wants the "recent activity" portion of the brief anchored to a specific date rather than "latest available" (default: since the last brief, or trailing 12 months if this is the first one), and a specific fund or manager to focus on if they only want part of the book.

**Identity grain:** alts are frequently held at a level *below* the household — an IRA, a trust, a single person, or one named account. Take the advisor's grain literally: "the Harrington IRA," "the Whitmore Trust," "Robert Harrington," or "the Northgate account" each mean that entity, not the whole household. Don't silently widen a named account up to its household, and don't narrow a household down to one account.

**Disambiguation rule:** never proceed on a name match alone, the same as every other skill in this plugin — if more than one client, household, or account matches the name, show the candidates and ask which one before building anything on it. This skill reads no CRM, so the matching happens in the reads: dispatch them on the name and grain as the advisor gave them, and a read that finds several candidates or a different household returns `IDENTITY MISMATCH` with what it saw — that is when you show the candidates and ask. Never call a platform's tools yourself to check the name first: that call is a read, and reads are dispatched (Data Gathering below). Where no read matched the name — nothing connected, or nothing found — say in the brief that the name and grain are as the advisor gave them.

Once you have the name and grain, **pull the alts book and the liquid/IPS picture in parallel** (Steps 1 and 2) — one missing source degrades only its own section, never the other. Before starting, tell the advisor what you're gathering and why, so a slow multi-source pull doesn't look like a silent hang. And once the client and grain are known, don't ask "should I start?" — narrate what you're doing and go; the approval gates here are the format conversion at the end and the /compliance recommendation, not permission to begin.

## Data Gathering — Steps 1 and 2 run at the same time

Steps 1 and 2 read different systems and share no state. **Dispatch them as `claude-for-financial-advisors:source-extract` reads, one per platform, in a single message**: one `Agent(claude-for-financial-advisors:source-extract)` call per read, all in the same response, each in the foreground (`run_in_background: false`) so every block comes back as its call's result inside this turn: iCapital, Addepar and CAIS for the alts book (Step 1), Orion Connect and Envestnet for the liquid book (Step 2), with Step 2's fields added to Addepar's read because it serves both steps. The five go out every time, whatever you expect a platform to hold — with one exception: when your tool search finds tools for more than one of the liquid-book platforms, their Step 2 reads wait on the book-of-record question below, and every other read still goes in the first message. **Writing each dispatch is where you look for its platform's tools**: take their names from your own tool list, or, where they aren't there, from a `ToolSearch` by the platform's own name, and put every name you found into that dispatch exactly as written — the full name, never a prefix you guessed and never the platform's name in a tool's place — because a read calls only the tools you name, by exactly the names you give. **Asking a platform's assistant is a read.** A question put to a platform's own assistant reads that platform, even where the platform keeps the question in the advisor's own history, so it is never a reason to leave the platform unread. A dispatch hands its read every tool you found for its platform, never a shorter list and never a note to avoid one, and a read you finish inline works from the same list: which of them a read calls is for the read's own instructions and the platform's provider file to decide. Where you found none — not in your list, nothing from the search, or no `ToolSearch` offered in this session — that dispatch says so in their place, and names no status for the read to return: the read's own contract decides that, and the brief reports what it returned. That search decides what each read is handed, never whether it is dispatched — only the advisor's book-of-record answer below holds a read back — and it never stands in for a read's return: what the brief says about a platform comes from its read (below). Make it yourself, never through a general-purpose helper. Hand each the household identity as you have it, the one system that subagent is to query, the tool names you found for it or that you found none, the field schema under its step heading, and the window its step states for that read.

**An alts platform the advisor asks you to read beyond those five** gets its own read the same way: one more `source-extract` dispatch in that same message, handed Step 1's schema and the tool names you found for it, and never read by you instead. Everything below about a read covers it, and Step 6's Sources line names it.

Each returns a filled schema block. They do not summarize, flag, or size anything against the IPS target — Steps 3 and 4 are yours, and they need the raw figures, not a subagent's read of them. **A platform's part of the brief is written from its read's block** — its figures, each with any qualifier the source states on it (an estimate, "approximately", a range, positions valued as of different dates), its `NOTHING FOUND` line and its "— pending" cells alike — or from your own inline read where Finish every read below sends you there. There is no third source: a platform with neither has not been read, and your own tool search is not a read.

**Finish every read in this turn.** A read whose dispatch errors, is refused because the concurrent-subagent limit is reached, returns `CANNOT CALL`, or hasn't come back by the time you would otherwise end your turn is yours to do inline — the same platform, the tools you found for it, the same schema — and its result goes into the brief exactly as a returned block would. Those four cases are the only times you call a platform's tools yourself before the brief is written, and each is something a dispatch did, so a platform you haven't dispatched has nothing to finish: never read one inline in place of its dispatch, ahead of it, or to check the name. A read you finish inline follows the plugin's provider file for its platform where there is one, as its dispatched read would: before your first call, list `${CLAUDE_PLUGIN_ROOT}/providers/`, and if it holds a folder named for that platform, read every file in it and follow it for the whole read. When a read you finish inline is of a source that answers in prose, read it as its dispatched read would. Ask one question naming every field. If the answer leaves fields out and returned a session or conversation id, ask once more on that id, naming only those fields; with no id, ask nothing more. Never ask in a new conversation, never two questions at once in one conversation, and never a second follow-up, so a field still unstated is not available. Fill a field only from a figure the source labels as that field. For a field it does not hold, quote its own words, and never turn them into a figure. Where the provider file differs from these rules on how to word a question, how many calls a conversation takes, or a reply an answer needs, follow the provider file; it never changes which household you read. Never end your turn with a read outstanding: a slower brief is the fallback, a half-built one never is. An `IDENTITY MISMATCH` is not outstanding — it is the question below — nor is a Step 2 read waiting on the book-of-record question below, which hasn't been dispatched; and no failure here is fixed by dispatching the same read again.

**Identity stays with you.** `claude-for-financial-advisors:source-extract` never resolves a household: if it returns `IDENTITY MISMATCH`, show the advisor the candidates, confirm, and re-dispatch. A `NOT CONNECTED` return is the Connector Placeholder Convention case when every read for its step returned it (Steps 1 and 2) — the subagent won't offer the manual fallback, because it isn't in the conversation. You do. One that comes back beside a read for its step that answered is not: the brief is built from what answered, with no placeholder sentence and no pending row for that platform, since nothing says the household holds anything there. Its Sources entry gives its status, and For the advisor (Step 6) asks whether the household holds anything there, offering to add it from an upload or a paste. A `NOTHING FOUND` return is neither: the platform was reached, searched, and holds nothing for this household — that is the empty result Step 3 describes, written with the search the read reports, never a "— pending" row, which says the data is still to come, and never a candidate question, which says it found someone else. A `PARTIAL` return is used as far as it goes: the fields it filled go in as returned, and each field it did not is "— pending [source]", naming the platform and the reason the read gives — never re-read to fill it, because a read stops at `PARTIAL` only where going on would take a write, which no read in this skill makes, or where every call it made returned an error, which a second read would only meet again. A read where some calls were answered and others returned an error comes back `OK`, and its fields are marked as Step 3 says. Asking which system to trust is yours too, under the Ask-Once, Then Route Convention. The alts book is a defined route, not a question: every alts read goes out, and Step 1 says which figure the brief uses and labels each with its platform. The liquid book is not: **if your tool search found tools for more than one of Orion Connect, Envestnet and Addepar**, each could answer Step 2 for this household, so the order is fixed — **the alts reads identify the household first** (an `IDENTITY MISMATCH` from any of them is settled before anything else), **then ask the advisor once which is the book of record for the household's liquid book and IPS target, then dispatch Step 2's read to that platform only.** While the question is open, Addepar's first read carries Step 1's fields only; if they name Addepar, its Step 2 fields go in a second read to it. A liquid platform they didn't name is not read for Step 2 (Addepar still gets its Step 1 read, and its Sources entry gives that read's status and says its liquid book wasn't read). If no alts read identified the household, don't read a liquid platform to find it: ask with the name as the advisor gave it, and the read you dispatch to the platform they name settles identity the usual way. The question comes when the alts reads return, whatever they returned — a match, `NOTHING FOUND`, or a failure — before any Step 2 read goes out. "It isn't in this one, so let me check the other" is exactly the read this rule forbids: which platform holds the liquid book is the advisor's to tell you, not yours to find out by reading. Never guess, and never merge two platforms' liquid figures. When they answer, offer to save the choice so they aren't asked again next session — the offer opens the reply that takes their answer, before your first read to the platform they named, even when their answer also hands you a different name to search: they paste *"For the [household] household, treat [system] as the book of record for the liquid book and IPS target. Don't ask me to choose again for this household."* into **Settings → General → Instructions for Claude** — Claude can't write those settings, so never offer to save it yourself or say you have. This check isn't one-time — a source the advisor mentions on the fly mid-gathering counts too, and asking again before merging it in. And if two systems were pulled anyway and return the same household at figures apart by orders of magnitude, follow the Magnitude-Conflict Convention: name the conflict, and exclude the outlier's figures from every table and total rather than quoting them as evidence.

## Step 1: Alts Book — the alts platforms (iCapital, Addepar or CAIS)

Alts can come from any of these platforms, and some households hold funds on more than one, so the Step 1 reads go to every one (see Data Gathering above): each that returns data is used, and every one returning `NOT CONNECTED` is the Convention case at the end of this step. Don't guess at a tool-name prefix like `mcp__icapital__*`; real connector tool names use opaque, unpredictable prefixes, which is why you take them from your own tool list or a search by the platform's name (Data Gathering above) and hand them to the read.

**Look for the tools before you trust the registry.** `ToolSearch` by the system's own name is where you look when a platform's tools aren't in your own list: the names that come back are the ones you hand its read, and if none do, its dispatch says so — whether the platform is connected is what that read returns. `ListConnectors` can answer "No installed connectors found" even in a session with several live, working connectors, and in some clients it renders a user-facing card rather than returning data at all. So it explains a gap, it never establishes one, and an empty result means **unknown**, never "nothing is connected". When it does return entries, read `enabledInChat`, not `connected`: `connected: true` with `enabledInChat: false` is authenticated but switched off for this chat, so tell the advisor they can enable it here rather than reporting it as unconnected; a missing or `null` `connected` is unknown, not disconnected.

- **iCapital** — the alts platform book: positions, valuations, cash flow, and iCapital-computed performance metrics.
- **Addepar** — publics and privates in one view, with lookthrough into the underlying holdings of private funds. Addepar names the funds it holds and classifies them by strategy and vintage year, and it is the path for capital calls, cash coverage, and reconciliation (see Step 2). Commitment and unfunded figures may come back empty here — take those from another alts platform that returns them, or mark the cells as Step 3 says, rather than reporting a zero as though the household had no commitment.
- **CAIS** — the alts platform book for funds held through CAIS.

Where more than one platform returns data, **label each figure with the platform it came from** rather than merging them into one undifferentiated list — the advisor needs to know which system to open to act on a row, and the platforms are not reconciled to each other. **No alts platform outranks another**, so for a fund more than one of them reports, which figure the brief uses is settled field by field, in this order, and never by which platform gave it:

1. **A field only one platform returns** comes from that platform, and the brief says so ("vintage year per Addepar"). A platform that answered without the field, or returned it empty, is not a figure to set against the other's.
2. **Figures at different as-of dates** are lag: the one with the latest as-of date is used, and every one is shown with its platform and date (the as-of comparison below).
3. **Figures that agree at the same as-of date**, or facts with no as-of date of their own that agree, such as a lockup end, are one figure, written once and labeled with every platform that gave it, so the advisor can see each system holds it. Where a NAV agrees only because one platform rounds it, show each as its platform gave it, and use the unrounded one.
4. **Figures that disagree at the same as-of date**, or such facts that disagree, are a genuine conflict (the as-of comparison below): the brief picks neither, and stops there. Ask the advisor which is right as a blocking question before the brief is finalized, never as one of the For the advisor questions the brief is written around (Step 6). A brief written before they answer says it is a draft, with the conflict open.

Never present a figure from one platform as though it came from another. (This is a defined route under the Ask-Once, Then Route Convention, not a question for the advisor: the platforms aren't reconciled to each other, so labeling each preserves information a single pick would lose.) Of the four, only the last stops the brief for the advisor. An export the advisor hands over follows the same order, its figures labeled as that platform's export ("per the Addepar export"), not as a read: the platform's Sources entry still gives what its read returned.

**Two sources' figures share a row only when they are the same fund**, and that is settled before anything is merged: a wrong merge puts one fund's figures under another's name. They are the same fund when the names match once case, spacing and punctuation are set aside, with the same fund number or series, and the same share class or none stated by either, whether the class is a column or part of the name. A pair that meets this is one fund, settled by this rule rather than by the advisor: don't ask them to confirm it, in For the advisor (Step 6) or anywhere else. Figures that agree across the two are what one fund on two sources looks like, never a reason to ask whether one source repeats the other. Names that would match but for one of those are unresolved: Fund V beside Fund VI, Class A beside Class I or beside no class at all, or a legal suffix only one carries. So is a position one source gives only as an identifier that no source ties to a name. A source can confuse similar names, so a difference like that proves neither one fund nor two. An unresolved pair keeps two rows, each source's figures under its own name, and For the advisor (Step 6) asks whether they are the same fund. Until they answer, both rows count, so every total and flag (Step 4) that counts both names the pair and says what it would be if they are one fund, counted once by the order above, or, where their figures differ at one as-of date, that as one fund they would be a conflict (the order's fourth case) and no single figure stands until the advisor says which is right, so the question that asks whether they are the same fund also asks which figure is right if they are: a total that counts one fund twice without saying so overstates the book. Names that differ beyond that are different funds, and nothing is asked. This holds for any two sources, whether reads or an export the advisor hands over.

**When two sources report the same fund, compare their figures only at the same as-of date.** This holds for any two sources, whether reads or an export the advisor hands over. Different as-of dates are lag, not a conflict — alts NAVs are marked on each platform's own schedule, so one platform is often a quarter behind another. Show each figure, labeled with its platform and its own as-of date, and don't ask the advisor to choose between them. The fund is still one position: count it once in every total and flag, using the figure with the latest as-of date, and say which one you used. The older figure is shown and feeds nothing else — no total and no flag, the stale as-of flag included (Step 4). Which figure counts is settled by this rule, not a choice you made, so it is not a question for the advisor: don't ask them to confirm it, in the For the advisor section (Step 6) or anywhere else. At the same as-of date the sources must agree — commitment and called-to-date exactly, NAV to rounding — and so must any fact that carries no as-of date of its own, such as a lockup end or a call's due date. A disagreement beyond that is a genuine conflict, and labeling both isn't enough: stop and surface it to the advisor as a blocking question before the brief is finalized, never resolving it yourself by picking one. Lag never explains figures apart by orders of magnitude, whatever their dates — that is the Magnitude-Conflict Convention (Data Gathering above).

Query the connected platform(s) for the client's alternative investment positions. Every commitment, NAV, call, distribution, fund name and metric comes from a read's return, a fund document, or the advisor — never from a guess, a prior brief, or knowledge of the manager:
- Fund/product name, manager, strategy (PE, private credit, real estate, hedge fund, etc.), and structure (drawdown commitment vs. evergreen/interval fund) — Addepar returns fund name, strategy and vintage; iCapital may return none of it, in which case take it from the advisor, an uploaded statement, or a document in the firm's document store rather than inferring it
- Commitment amount, called-to-date, and NAV, with the as-of date for each
- Unfunded commitment remaining
- Recent activity: capital calls and distributions in the lookback window (default: since the last brief, or trailing 12 months if this is the first one). When it's unclear which applies, use trailing 12 months, say so where the activity is reported, and ask in the brief's close (Step 6) — don't hold the brief for the answer.
- Lockup/liquidity terms (lockup end date, redemption windows/gates, or "committed capital, no redemption" for drawdown funds) — these usually live in the fund's own documents rather than in a platform field, so expect to source them from a document in the firm's document store, an uploaded statement, or the advisor. Never assume a standard lockup for the structure, and mark the cell as Step 3 says: "not available" with the platform's own words where a read answered without them, and "— pending [source]" where nothing has answered for them yet or an error kept them from a read
- Cash-flow detail per position: contributions, distributions, subscriptions, redemptions, and remaining unfunded commitment. Note which fund holds the largest share of the remaining unfunded — that's the one most likely to generate the next call.

  Classify each transaction by its **type**, not by whether its amount is positive or negative — signs are not a reliable indicator of direction here. And sort by trade date yourself before calling anything "recent": activity may arrive ordered by when it was last edited.

**This read is time-bounded in parts**, so the dispatch tells its extractor the window for each part as well as the schema: recent activity covers the lookback window, ending at the advisor's cutoff date if they gave one (Inputs); commitment, called-to-date, paid-in, unfunded, each position's cumulative cash flows and the platform's performance metrics are inception-to-date; NAV is the latest the platform reports.

### Performance metrics — pass through, never recalculate

Report performance metrics **as the alts platform computed them** — IRR, TVPI, DPI, RVPI. Narrate and rank them (best and worst, early vs. mature); never recompute one, never derive one the platform didn't return, and cite the platform on the numbers.

- A metric the platform answered without is **"not available"** (one an error kept from the read is pending, Step 3) — not a guess, not a dash implying zero, and never a different metric substituted in. MOIC and TWR are commonly asked for and commonly absent; say so rather than offering TVPI in their place.
- **Returns are inception-to-date.** There is no per-quarter IRR to report, so don't compute one from period figures.
- **Check whether IRR arrives as a decimal fraction** before display, and flag an implausibly large result as reflecting an early or unusual cost basis rather than presenting it as a return the advisor can explain.
- **Say whether figures are net or gross**, and don't mix the two in one comparison.
- **Report commitment, called, and unfunded as three separate figures.** Don't derive a "% funded" from them or reconcile them against each other — they're reported independently and aren't meant to tie, and dividing them can produce a figure over 100%. If a platform reports a paid-in percentage itself, use that and cite it; otherwise leave it out rather than calculating one. Same for two different value figures on one position: show one, say which.
- **Lifetime figures need lifetime windows.** On some platforms, columns like called-to-date, paid-in, and total commitment are computed over the query window — a trailing-12-month pull can understate called-to-date or return commitments as zero. Pull cumulative figures with an inception-wide window, prefer a field that stores the lifetime total over one computed across a window, and when two sources both carry the figure, cross-check them and surface a disagreement rather than picking one silently. State the window behind any windowed figure.

> **Connector Placeholder Convention:** if every alts read (iCapital, Addepar and CAIS) returns `NOT CONNECTED`, say: *"This is where I'd make a call out to [platform] to pull [client]'s alts positions once that connector is available."* Then offer the fallback: the advisor can upload a statement/export (PDF/CSV) or paste position details. Don't wait for it — write the brief now (Step 6): the position table carries one row of "— pending [source]" cells in place of the positions you couldn't pull (never an invented fund or figure), each flag is named with what it's missing, and the questions you owe the advisor sit in the close *after* the file exists. A brief that is all pending rows is still the deliverable; a question with no brief behind it is a stall. Anything the advisor provides afterwards is a fresh pass over the same brief.

## Step 2: Liquid Book & IPS Target — the portfolio platform (Orion Connect, Addepar or Envestnet)

Pull the rest of the household picture so alts can be sized in context:
- Total liquid/investable assets and current cash balance
- IPS or model target allocation to alternatives (%) — **check the connected platform for it first.** If a platform exposes target allocations or IPS bands, use them and cite the platform. Not every platform surfaces targets even when it holds them, so if nothing comes back, ask the advisor for the target or accept a pasted IPS — and say which of the two the number came from, since a target the advisor supplied from memory carries different weight than one read from the system of record.
- Household AUM for sizing alts against the total. If the connected platform reports allocation or exposure percentages itself, use those and cite them rather than summing an alts NAV onto a liquid balance by hand — the two may be valued as of different dates, and a platform-computed percentage is the defensible number. If you do have to combine figures, whether an alts NAV onto a liquid balance or one fund's NAV onto another's for an alts total, say which values and as-of dates you combined, and present the result as approximate. Where those dates differ, call it an estimate valued as of different dates, never a value at one date.

Follow the same **Connector Placeholder Convention** as Step 1 — if the reads for all three return `NOT CONNECTED`, fail gracefully: say so, then offer the manual fallback (paste, upload, or skip) and continue to the brief with the liquid/IPS figures marked "— pending [source]".

**A portfolio system that runs reports but returns no holdings** is worked with the way @${CLAUDE_PLUGIN_ROOT}/partials/rules/report-only-systems.md says. In this brief its read supplies at most the household's current value, so cash and the IPS target are "not available" from it (Step 3), and For the advisor (Step 6) asks the advisor for both.

**When Addepar is connected**, it answers the capital-call and cash questions directly, and these feed the flags in Step 4:
- **Upcoming capital activity** — future-dated calls by fund and date, returned alongside the household's cash balances so coverage is assessed against real cash rather than an estimate. Forward-looking only: it does not return calls that already happened.
- **Private-fund cash movements** — recent calls, contributions and distributions matched against actual cash-account activity, which answers "did that call clear?" rather than only "was it announced?" Use the platform's own matches; report an unmatched item as unmatched rather than pairing it yourself.

A call that is upcoming has not cleared — never describe it as funded, and never subtract it from the cash balance the brief reports: that balance is the figure the platform returned. Weighing upcoming calls against that cash is Step 4's first flag, and that is where the comparison is made.

**This read is time-bounded in parts**, so the dispatch tells its extractor the window for each part as well as the schema: the balances, the IPS target and household AUM are the latest the platform reports; the private-fund cash movements cover Step 1's lookback window, ending at the advisor's cutoff date if they gave one (Inputs); and the upcoming capital activity is every future-dated call the platform returns, never cut to the lookback.

**Documents, if the firm's document store is connected.** Find its tools the same way you found the platforms' — your own tool list, or `ToolSearch` by the product's own name (for example @${CLAUDE_PLUGIN_ROOT}/partials/connectors/storage-examples.md) — and if they come back, offer to search it for the household's fund documents — capital call notices, subscription agreements, K-1s, quarterly letters — which often carry terms and dates the platforms don't expose. This is additive: if no document store is connected, or a search finds nothing, say so in one line and continue. Never block or delay the brief on document search.

## Step 3: Assemble the Position Table

| Fund | Manager/Strategy | Commitment | Called-to-Date | NAV | Unfunded | Recent Activity | Lockup/Liquidity | As-of Date |
|------|------------------|-----------|-----------------|-----|----------|-----------------|-------------------|-----------|

One row per position. A fund more than one source reports, whether reads or an export the advisor hands over, is still one row, its cells filled as Step 1 orders: a cell they fill at different as-of dates carries each figure with its source and its own as-of date, and a figure they agree on at the same as-of date is written once, with every source that gave it, unless one source rounds a NAV the other states in full, which shows each. **Recent Activity** carries the fund's calls and distributions from the lookback window (Step 1) and, after them, any upcoming call for that fund (Step 2), marked upcoming with its amount and due date — the flags in Step 4 cite these rows, so a call that is only mentioned elsewhere leaves the cash flag with no row to point at. A cell with no figure says which of two things is true, and never guesses. **"not available"**: a platform answered and does not hold the field, or did not state it when asked. A line under the table names each such field for that fund with the platform's reason, in its own words where the read quotes them. **"— pending [source]"**: nothing has answered for the figure yet, and [source] names what would supply it: a platform not yet connected, a `PARTIAL` read, a call that returned an error from the platform, or a fund document or the advisor where Step 1 looks there. An error is not an answer about the field, since it says nothing about whether the platform holds it, so a field kept from a read by an error is "— pending [source]" in an `OK` read as in a `PARTIAL` one, even where the read marked it "not available", and the line under the table quotes the error in the platform's own words. The error rule is for a field no answer covered: a field a source already answered without, including one a prose source's first answer did not state, stays "not available" even if a later call about it, a follow-up, errors or is refused, so no field gets both markers. What the reads returned decides between the two, not who could still supply the field: a field a read answered without is "not available" even where Step 1 also looks to a document or the advisor for it, and its line under the table says where it can still come from. The metrics table below uses the same two markers.

**A zero is not the same as "not reported."** A figure that comes back empty or zero from a platform that doesn't carry it is "not available", never `$0` or `0%`: "$0 unfunded" tells an advisor the commitment is fully drawn, which is a different and possibly wrong statement. Put a zero in a cell only when the platform reports it as a real value for that field.

**A figure under another metric is not a substitute for the column's.** When a read returns a figure under a different name than the column's (an estimated position value where the column is NAV, a purchase amount where it is Commitment), show it on that fund's line under the table, under the platform's own name for it and with the date the platform gives it, never in the NAV or Commitment column, which stays "not available". That date belongs to that figure, whatever the platform calls it: a "NAV Date" beside an estimated position value dates that value, and is neither a NAV's as-of date nor the row's As-of Date.

**An empty result is an answer, not a gap to fill.** If no positions come back — a read's `NOTHING FOUND` — the table isn't built: say "no alts positions found for [client] in [platform]" and name what the read searched, so the advisor can tell a real absence from a bad search. Never assemble an illustrative table in the space. A zero result may mean the client holds nothing or that the advisor isn't entitled to see that book; don't assert which, and suggest they confirm entitlements if they expected positions.

Put performance metrics in a **second table** rather than widening this one past readability — one row per fund and a column for each of IRR, TVPI, DPI and RVPI, with the marker Step 3 gives in any cell the source didn't return. Say in a line above it that these are the platform's own computed figures, as of the report date, and whether they are net or gross. Where no fund has any of the four, leave the table out: each fund's line under the position table names all four with the marker Step 3 gives and the platform's reason.

**Naming rows:** iCapital may identify a position only by an internal product id, without fund name, manager, or strategy. Don't infer any of them — from the id, a prior brief, or knowledge of the manager. If Addepar is connected, use the fund name, strategy, and vintage year it returns and attribute them to Addepar. Otherwise label the row with the identifier given, say the name isn't available, and offer to take it from the advisor or an uploaded statement; a wrong fund name on a meeting document is worse than a missing one.

## Step 4: Flags

Surface what actually needs the advisor's attention — this is the point of the brief, not just the data dump above:

- **Cash needed for upcoming calls**: any known/expected near-term capital calls vs. the household's current cash balance — this is where upcoming calls are weighed against cash (Step 2), so do the comparison here and show it. Flag if calls would draw cash below a reasonable buffer. If the advisor hasn't given a threshold, the flag is still made: state the buffer you assumed, as a figure, measure the calls against it, and ask for their threshold in the close. A missing threshold never means the flag is skipped or made against no buffer.
- **Alts % vs. target**: alts as a share of household AUM against the IPS target, flagging meaningful drift either direction. Say which basis you used — NAV alone, or NAV plus unfunded — and unless the advisor has already said which the firm uses, ask in the brief's close (Step 6) whether the firm counts unfunded commitment toward the target: it materially changes the answer. Prefer a platform-reported allocation percentage over one you compute, and note where the target itself came from (see Step 2).
- **Concentration**: any single manager, strategy, or vintage year that's an outsized share of the alts book.
- **Unfunded concentration**: which fund holds the largest share of remaining unfunded commitment — the likeliest source of the next call, and the one to watch against cash.
- **Stale as-of data**: private-fund NAVs typically lag a full quarter. Flag any position whose as-of date is older than ~100 days so the advisor knows the number isn't current, not that nothing changed.

If a flag can't be evaluated because its input is missing — no IPS target, no cash balance, no as-of date — **name the flag and say what's missing**, rather than dropping it from the list. A flag that silently disappears reads as "nothing to worry about here," which is not the same as "this couldn't be checked."

## Step 5: A Platform's Disclaimer Is a Link, Never Its Text

**No platform's disclaimer, terms or disclosure text goes in the brief** — not quoted, not paraphrased, not summarized — and no read is asked for it, so a dispatch's schema never names one. The same holds for the disclosure pages of a statement or export the advisor hands over. A platform's terms are its own and change when it chooses, so the brief points to them rather than keeping a copy that can go out of date. Where a read returned a link to its platform's own disclaimer or terms page, that link goes whole into the platform's entry in the Sources line (Step 6); where none did, the brief says nothing about that platform's disclaimer. Never write disclaimer text yourself, and never carry wording forward from another brief.

A figure's own qualifiers are not disclaimers: an as-of date, an "estimate" or "approximately", or the name a platform gives a metric stays with its figure, as Data Gathering says.

## Step 6: Output

Write the brief to a markdown file first. If the file you are about to write is already in the working folder, ask the advisor whether to replace it before you write, and never overwrite it without their say-so. It carries client data, so it holds what this review needs and nothing more:
- A meeting-ready brief opening with an **Executive Summary** — two or three sentences on the household's alts picture, in plain English, including how it sits against the IPS target. This is the same summary the chat reply opens with, not a second one written for chat, and it goes above the analysis rather than after it. Where a read returned nothing or the target is unknown, it says so here instead of summarizing a picture the brief doesn't hold.
- Then the position table, then the flags — the flags cite rows in the table, so the table belongs above them. Give the flags their own heading so an advisor short on time can go straight to it.
- Cite the source platform for the alts data — iCapital, Addepar, CAIS, or more than one, naming which one each figure came from when the book spans more than one (Step 1) — and give a **Sources** line above the position table naming each platform read (the five, and any the advisor named) with the status its read returned (`OK`, `NOT CONNECTED`, `NOTHING FOUND`, `PARTIAL`), or, for one you finished inline, that you read it yourself and why, or, for a liquid platform the advisor didn't name as book of record, "not read — [system] is the book of record". A platform's disclaimer appears only as the link Step 5 describes, in that platform's entry.
- **Where a source said where its answer came from, the brief keeps it**, so the advisor, or anyone reviewing the brief, can check a figure against the platform that gave it. A citation a read returned after a value stays beside that figure, or in a numbered note under the table that the figure points to, and is never moved to another figure or dropped. It always names the platform it came from and keeps its citation id and page, so a reader can tell which system to check the figure against, and where: carry it in the form the read gave it, add the platform's name where that form lacks it, and shorten nothing in it but the document's name. Each link a read returned under `sources:` goes whole into that platform's entry in the Sources line, after its status, whatever the status was. That entry is the brief's one place for the link: never a list of links of its own, under the table or anywhere else. When the advisor asks to see the source behind a citation a read returned, list `${CLAUDE_PLUGIN_ROOT}/providers/`, and if it holds a folder named for that platform, read every file in it and follow what it says about showing a cited source. That is the advisor's request, not a read, and adds nothing to the brief. With no such folder, or nothing in it about showing a source, say you can't open the source from here, and give the citation and the link as the brief carries them.
- Then a short **For the advisor** section naming every question the brief was written around rather than waiting on — each asked as a question the advisor can answer in a word, not as a default you've noted ("I'll use trailing 12 months unless you say otherwise" states a choice; "Is trailing 12 months the right window, or is there a prior brief to measure from?" asks one): which lookback window to use if you defaulted to trailing 12 months (Step 1), whether the firm counts unfunded commitment toward the target (Step 4), their cash-buffer threshold if you assumed one (Step 4), whether two positions Step 1 could not match are the same fund, whether the household holds anything on a platform whose read came back `NOT CONNECTED` beside one for its step that answered, and if so, that an upload or a paste adds it (Data Gathering), and anything a "— pending [source]" cell is waiting for, or a "not available" one could still take from the advisor or a document (Step 3). These are asked here, in the file, and again in the chat — never instead of the file.
- If the advisor asked for the whole household picture — or the request reads that way, not just the alts sleeve — say in the brief that this covers alts only and point at **/portfolio-rebalance-review** for the full multi-asset drift review and rebalance prep.
- If any part of this brief will be shared with the client directly, recommend running it through **/compliance** first — this skill produces an advisor-facing prep document, not pre-cleared client communication.

**Summary-First Convention:** the chat after the file **opens with the same Executive Summary that opens the brief** — the same sentences, not a second summary written for chat — and then closes. The position table and the flags stay in the file; don't walk the advisor through what they can read.

That close is one short set, with nothing between its parts: **two to four directions to go deeper**, the **format question** — would they like it converted to .docx or .pdf, created only if they ask (markdown is the first-pass deliverable; heavy formats are materially slower) — and the **For the advisor** questions from the file, asked again here. **Where a same-date conflict is open** (Step 1), its blocking question comes first, before that set, and the format question waits for the answer: a draft is not converted to .docx or .pdf. **Only offer directions this run can actually deliver:** a fund-level look is a direction only into positions a platform actually returned, and a sleeve the reads came back empty or `NOT CONNECTED` on is not something waiting to be shown. **Where no read returned positions at all, the set is shorter rather than padded** — the manual fallback the Connector Placeholder Convention already owes (upload a statement or export, paste position details) is what the close offers, and it stands in for the directions rather than sitting beside them. Two directions is a floor for a run that produced something, never a quota met by naming a direction that leads nowhere.

## Out of Scope

- **No fund recommendations.** This skill reports what's on platform and flags what needs attention — it does not suggest adding, dropping, or replacing a fund or manager.
- **No NAV/IRR forecasting or projections.** Report only actuals as reported by the source platform. Never estimate future NAV, project IRR, or otherwise forward-look.
- **No allocation simulations.** Questions like "what if we added 10% private equity?" are out of scope — say that scenario modeling is outside this brief.
- **No recalculated or hypothetical performance.** "Recalculate IRR assuming a higher exit multiple," "what will NAV be next quarter," and similar are out of scope — the metrics are the platform's computed figures, and re-deriving them under different assumptions produces a number no system will stand behind. Say so plainly and offer what the record does show.
- **No transactions.** This skill never initiates a subscription, capital call funding, or redemption — those go through the advisor's normal workflow on their alts platform (for example CAIS or iCapital).

## Important Notes

A summary; each rule is stated in the step it governs.

- Never fabricate commitment amounts, NAVs, call/distribution history, fund names, or performance metrics. Missing data is "not available" or "— pending [source]", never a guess (Steps 1 and 3).
- **A zero is not the same as "not reported"** (Step 3).
- **An empty result is an answer, not a gap to fill** (Step 3).
- This skill covers the alts sleeve specifically. For a full multi-asset-class drift review and rebalance prep, that's **portfolio-rebalance-review** (`/portfolio-rebalance-review`) — Step 6 says to point at it in the brief whenever the advisor wants the whole household picture rather than just alts.
- **Lead the chat response with the brief's Executive Summary**, then offer two to four directions this run can actually deliver — fewer, or none, where no read returned positions — and the position table and the flags stay in the file (Step 6).
- Treat client data as confidential; only include what's needed for this review (Step 6).
